# SessionStore reference adapters

> **Reference implementations. Not published to npm, not maintained as production code.**

Reference [`SessionStore`](https://www.npmjs.com/package/@anthropic-ai/claude-agent-sdk)
implementations for S3, Redis, and Postgres — copy the directory you need into
your project, install the backend client, and wire it into
`query({ options: { sessionStore } })`.

These adapters live under `examples/` so the SDK package stays free of
heavyweight optional dependencies. They are not part of the published
`@anthropic-ai/claude-agent-sdk` package and are not built or tested by this
repository's CI. Each adapter passes the 14-contract conformance suite in
[`shared/conformance.ts`](shared/conformance.ts).

| Adapter | Backend client | Unit tests | Live tests |
| --- | --- | --- | --- |
| [`s3/`](s3/) | `@aws-sdk/client-s3` | in-process mock | env-gated (`SESSION_STORE_S3_*`) |
| [`redis/`](redis/) | `ioredis` | in-process mock | env-gated (`SESSION_STORE_REDIS_URL`) |
| [`postgres/`](postgres/) | `pg` | constructor only | env-gated (`SESSION_STORE_POSTGRES_URL`) |

## Layout

Each adapter is a self-contained package:

```
{s3,redis,postgres}/
  src/{Backend}SessionStore.ts   # the adapter — copy this into your project
  src/index.ts
  test/                          # unit + env-gated live conformance
  demo.ts                        # runnable query() + resume round-trip
  package.json
  tsconfig.json
shared/
  conformance.ts                 # 14-contract behavioral suite
```

## Running an example

```bash
cd examples/session-stores/redis
npm install                # or: bun install
npm test                   # mock-backed unit tests, no Redis needed

# live conformance (requires a real backend)
docker run -d -p 6379:6379 redis:7-alpine
SESSION_STORE_REDIS_URL=redis://localhost:6379/0 npm run test:live

# end-to-end demo against the SDK (requires ANTHROPIC_API_KEY)
SESSION_STORE_REDIS_URL=redis://localhost:6379/0 npm run demo
```

The S3 and Postgres directories follow the same pattern — see each `demo.ts`
header for the corresponding `docker run` and env vars.

## Validating your own adapter

When you copy an adapter into your project (or write a new one), assert it
satisfies the protocol's behavioral contracts with the vendored conformance
harness. It works with bun:test, Vitest, Jest, or node:test: pass in your
runner's `test` function.

```typescript
import { describe, test } from 'vitest'
import { foldSessionSummary } from '@anthropic-ai/claude-agent-sdk'
import { runSessionStoreConformance } from './conformance.ts'

describe('MyStore', () => {
  runSessionStoreConformance(async () => new MyStore(/* fresh isolated state */), {
    test,
    foldSessionSummary, // only needed if MyStore implements listSessionSummaries
  })
})
```

The factory must return a fresh, isolated store on every call (e.g. unique
table name, key prefix, or bucket prefix).

Checks for optional methods your adapter doesn't implement pass without testing
anything. None of the example adapters implements `listSessionSummaries`.

## Production checklist

These adapters are reference code. Before running one in production, work
through the relevant items below.

### All adapters

- The conformance suite proves *correctness*, not *resilience* — load-test
  your adapter under your expected throughput.
- `append()` failures are logged and surfaced as a stream error message; they
  never block the conversation. Monitor for these so silent mirror gaps don't
  go unnoticed.
- The SDK never deletes from your store unless you call `deleteSession()` with
  `delete()` implemented. Retention is your responsibility — implement TTL,
  lifecycle policies, or scheduled cleanup according to your compliance
  requirements.
- Local-disk transcripts under `CLAUDE_CONFIG_DIR` are swept independently by
  the CLI's `cleanupPeriodDays` setting.

### S3

- Required IAM actions on the bucket/prefix: `s3:PutObject`, `s3:GetObject`,
  `s3:ListBucket`, `s3:DeleteObject`.
- Part-file ordering uses the **client-side wall clock**. Multiple writer
  instances with clock skew >1s may produce out-of-order `load()` results. Use
  NTP or a single writer per session.
- Consider S3 lifecycle policies for retention.
- For sessions with >1000 part files, `load()` paginates correctly but latency
  grows linearly; consider periodic compaction.

### Redis

- Set `maxmemory-policy noeviction` (or use a dedicated DB) — eviction will
  silently drop session data.
- Lists are unbounded; implement TTL via `EXPIRE` in a subclass if needed.
- Redis Cluster: keys with the same `{projectKey}:{sessionId}` prefix should
  hash to the same slot — wrap in `{...}` hash tags if using Cluster.

### Postgres

- Size the `pg.Pool` for expected concurrent sessions; don't share a pool
  with request-handler code that holds connections.
- `jsonb` reorders object keys — contract-safe (the SDK never byte-compares
  entries), but don't byte-compare yourself.
- Add a retention job (`DELETE WHERE created_at < ...`) — the table grows
  unbounded.

---

## S3 — `s3/src/S3SessionStore.ts`

Stores transcripts as JSONL part files:

```
s3://{bucket}/{prefix}{projectKey}/{sessionId}/part-{epochMs13}-{rand6}.jsonl
```

Each `append()` writes a new part; `load()` lists, sorts, and concatenates
them.

```typescript
import { S3Client } from '@aws-sdk/client-s3'
import { query } from '@anthropic-ai/claude-agent-sdk'
import { S3SessionStore } from './S3SessionStore.js'

const store = new S3SessionStore({
  bucket: 'my-claude-sessions',
  prefix: 'transcripts',
  client: new S3Client({ region: 'us-east-1' }),
})

for await (const message of query({
  prompt: 'Hello!',
  options: { sessionStore: store },
})) {
  if (message.type === 'result' && message.subtype === 'success') {
    console.log(message.result)
  }
}
```

### Live S3 end-to-end

```bash
docker run -d -p 9000:9000 minio/minio server /data
docker run --rm --network host minio/mc \
  sh -c 'mc alias set local http://localhost:9000 minioadmin minioadmin && mc mb local/test'

cd examples/session-stores/s3
npm install
SESSION_STORE_S3_ENDPOINT=http://localhost:9000 \
SESSION_STORE_S3_BUCKET=test \
SESSION_STORE_S3_ACCESS_KEY=minioadmin \
SESSION_STORE_S3_SECRET_KEY=minioadmin \
  npm run test:live
```

---

## Redis — `redis/src/RedisSessionStore.ts`

Backed by [`ioredis`](https://github.com/redis/ioredis).

```typescript
import Redis from 'ioredis'
import { query } from '@anthropic-ai/claude-agent-sdk'
import { RedisSessionStore } from './RedisSessionStore.js'

const store = new RedisSessionStore({
  client: new Redis({ host: 'localhost', port: 6379 }),
  prefix: 'transcripts',
})

for await (const message of query({
  prompt: 'Hello!',
  options: { sessionStore: store },
})) {
  if (message.type === 'result' && message.subtype === 'success') {
    console.log(message.result)
  }
}
```

### Key scheme

```
{prefix}:{projectKey}:{sessionId}             list   — main transcript entries (JSON each)
{prefix}:{projectKey}:{sessionId}:{subpath}   list   — subagent transcript entries
{prefix}:{projectKey}:{sessionId}:__subkeys   set    — subpaths under this session
{prefix}:{projectKey}:__sessions              zset   — sessionId → mtime(ms)
```

Each `append()` is an `RPUSH` plus an index update in a single `MULTI`;
`load()` is `LRANGE 0 -1`.

### Live Redis end-to-end

```bash
docker run -d -p 6379:6379 redis:7-alpine
cd examples/session-stores/redis
npm install
SESSION_STORE_REDIS_URL=redis://localhost:6379/0 npm run test:live
```

---

## Postgres — `postgres/src/PostgresSessionStore.ts`

Backed by [`pg`](https://node-postgres.com/).

```typescript
import { Pool } from 'pg'
import { query } from '@anthropic-ai/claude-agent-sdk'
import { PostgresSessionStore } from './PostgresSessionStore.js'

const pool = new Pool({ connectionString: process.env.DATABASE_URL })
const store = new PostgresSessionStore({ pool })
await store.ensureSchema() // idempotent CREATE TABLE IF NOT EXISTS

for await (const message of query({
  prompt: 'Hello!',
  options: { sessionStore: store },
})) {
  if (message.type === 'result' && message.subtype === 'success') {
    console.log(message.result)
  }
}
```

### Schema

One row per transcript entry; `id` (a `BIGSERIAL`) orders entries within a
`(project_key, session_id, subpath)` key:

```sql
CREATE TABLE claude_session_entries (
  id          BIGSERIAL PRIMARY KEY,
  project_key TEXT NOT NULL,
  session_id  TEXT NOT NULL,
  subpath     TEXT,               -- NULL = main transcript
  entry       JSONB NOT NULL,
  created_at  TIMESTAMPTZ NOT NULL DEFAULT NOW()
);
CREATE INDEX claude_session_entries_key_idx
  ON claude_session_entries (project_key, session_id, subpath, id);
```

`append()` is a single multi-row `INSERT`; `load()` is
`SELECT entry ... ORDER BY id`.

### JSONB key ordering

Entries are stored as `jsonb`, which **reorders object keys** on read-back.
This is explicitly allowed by the `SessionStore` contract — `load()` requires
*deep-equal*, not *byte-equal*, returns. If you need byte-stable storage,
switch the column to `json` (preserves text as-is) or `text`.

### Live Postgres end-to-end

There is no in-process Postgres mock comparable to `ioredis-mock`, so the
Postgres conformance tests run **live-only**. They skip automatically unless
`SESSION_STORE_POSTGRES_URL` is set:

```bash
docker run -d -p 5432:5432 -e POSTGRES_PASSWORD=postgres postgres:16-alpine
cd examples/session-stores/postgres
npm install
SESSION_STORE_POSTGRES_URL=postgresql://postgres:postgres@localhost:5432/postgres \
  npm run test:live
```

Each run creates a random-suffixed table and `DROP`s it on teardown.

---

## Resume

All three adapters support resume the same way:

```typescript
for await (const message of query({
  prompt: 'Continue where we left off',
  options: {
    sessionStore: store,
    resume: 'previous-session-id',
  },
})) {
  // ...
}
```
